# Individual Contributor License Agreement ("Agreement") v2.2

Thank you for your interest in the Claude for Financial Advisors project (the "Project"), owned and managed by Anthropic, PBC (the "Company"). To clarify the intellectual property license granted with Contributions from any person or entity, the Company must have on file a signed Contributor License Agreement ("CLA") from each Contributor, indicating agreement with the license terms below. This agreement is for your protection as a Contributor as well as the protection of the Company and its users. It does not change your rights to use your own Contributions for any other purpose.

You accept and agree to the following terms and conditions for Your Contributions (present and future) that you submit to the Company. In return, the Company shall not use Your Contributions in a way that is contrary to the public benefit or inconsistent with its bylaws in effect at the time of the Contribution. Except for the license granted herein to the Company and recipients of software distributed by the Company, You reserve all right, title, and interest in and to Your Contributions.

## 1. Definitions

"You" (or "Your") shall mean the copyright owner or legal entity authorized by the copyright owner that is making this Agreement with the Company. For legal entities, the entity making a Contribution and all other entities that control, are controlled by, or are under common control with that entity are considered to be a single Contributor. For the purposes of this definition, "control" means (i) the power, direct or indirect, to cause the direction or management of such entity, whether by contract or otherwise, or (ii) ownership of fifty percent (50%) or more of the outstanding shares, or (iii) beneficial ownership of such entity.

"Contribution" shall mean any original work of authorship, including any modifications or additions to an existing work, that is intentionally submitted by You to the Company for inclusion in, or documentation of, any of the products owned or managed by the Company (the "Work"). For the purposes of this definition, "submitted" means any form of electronic, verbal, or written communication sent to the Company or its representatives, including but not limited to communication on electronic mailing lists, source code control systems, and issue tracking systems that are managed by, or on behalf of, the Company for the purpose of discussing and improving the Work, but excluding communication that is conspicuously marked or otherwise designated in writing by You as "Not a Contribution."

## 2. Grant of Copyright License

Subject to the terms and conditions of this Agreement, You hereby grant to the Company and to recipients of software distributed by the Company a perpetual, worldwide, non-exclusive, no-charge, royalty-free, irrevocable copyright license to reproduce, prepare derivative works of, publicly display, publicly perform, sublicense, and distribute Your Contributions and such derivative works.

## 3. Grant of Patent License

Subject to the terms and conditions of this Agreement, You hereby grant to the Company and to recipients of software distributed by the Company a perpetual, worldwide, non-exclusive, no-charge, royalty-free, irrevocable (except as stated in this section) patent license to make, have made, use, offer to sell, sell, import, and otherwise transfer the Work, where such license applies only to those patent claims licensable by You that are necessarily infringed by Your Contribution(s) alone or by combination of Your Contribution(s) with the Work to which such Contribution(s) was submitted. If any entity institutes patent litigation against You or any other entity (including a cross-claim or counterclaim in a lawsuit) alleging that your Contribution, or the Work to which you have contributed, constitutes direct or contributory patent infringement, then any patent licenses granted to that entity under this Agreement for that Contribution or Work shall terminate as of the date such litigation is filed.

## 4. Legal Entitlement

You represent that you are legally entitled to grant the above license. If your employer(s) has rights to intellectual property that you create that includes your Contributions, you represent that you have received permission to make Contributions on behalf of that employer, that your employer has waived such rights for your Contributions to the Company, or that your employer has executed a separate Corporate CLA with the Company.

## 5. Original Creation

You represent that each of Your Contributions is Your original creation (see section 7 for submissions on behalf of others). You represent that Your Contribution submissions include complete details of any third-party license or other restriction (including, but not limited to, related patents and trademarks) of which you are personally aware and which are associated with any part of Your Contributions.

## 6. Support and Warranties

You are not expected to provide support for Your Contributions, except to the extent You desire to provide support. You may provide support for free, for a fee, or not at all. Unless required by applicable law or agreed to in writing, You provide Your Contributions on an "AS IS" BASIS, WITHOUT WARRANTIES OR CONDITIONS OF ANY KIND, either express or implied, including, without limitation, any warranties or conditions of TITLE, NON-INFRINGEMENT, MERCHANTABILITY, or FITNESS FOR A PARTICULAR PURPOSE.

## 7. Third-Party Work

Should You wish to submit work that is not Your original creation, You may submit it to the Company separately from any Contribution, identifying the complete details of its source and of any license or other restriction (including, but not limited to, related patents, trademarks, and license agreements) of which you are personally aware, and conspicuously marking the work as "Submitted on behalf of a third-party: [named here]".

## 8. Notification

You agree to notify the Company of any facts or circumstances of which you become aware that would make these representations inaccurate in any respect.
