# Code of Conduct

## Our commitment

We are committed to providing a welcoming and respectful environment for everyone who participates in this project, regardless of age, body size, disability, ethnicity, gender identity and expression, level of experience, nationality, personal appearance, race, religion, or sexual identity and orientation.

## Expected behavior

* Use welcoming and inclusive language.
* Respect differing viewpoints and experiences.
* Accept constructive criticism gracefully.
* Focus on what is best for the community and the project.
* Show empathy toward other community members.

## Unacceptable behavior

* Harassment, intimidation, or discrimination in any form.
* Trolling, insulting or derogatory comments, and personal or political attacks.
* Public or private harassment.
* Publishing others' private information without explicit permission.
* Other conduct that could reasonably be considered inappropriate in a professional setting.

## Scope

This Code of Conduct applies to all project spaces, including issues, pull requests, discussions, and any other communication channels associated with this project. It also applies when an individual is representing the project in public spaces.

## Reporting

If you experience or witness unacceptable behavior, contact a project maintainer directly through GitHub, or open an issue if the report does not need to be private. Reports will be reviewed and treated as confidentially as the reporting channel allows.

## Enforcement

Participants who violate this Code of Conduct may be warned, temporarily banned, or permanently removed from project participation, as determined by the project maintainers. Maintainers who do not follow or enforce this Code of Conduct may face the same consequences.

## Attribution

This Code of Conduct is adapted from the Contributor Covenant, version 2.1.
