# Contributing to Claude for Financial Advisors

**This repository is not actively maintained or monitored.** It is published as a reference implementation. Pull requests and issues may not receive a response. The guidance below is for anyone forking or adapting the plugin, and applies to any pull request that does get reviewed.

Everything in this repo is Markdown and JSON.

## Before your first PR

Sign the CLA. The first time you open a pull request, the CLA Assistant bot will comment with a link to the [CLA](CLA.md) and ask you to confirm. Reply with `I have read the CLA Document and I hereby sign the CLA` and the check will pass. You only need to do this once.

## What goes where

- **Skills** live in `skills/<skill-name>/SKILL.md`, with the same frontmatter the existing skills use (`name`, `description`). Keep the description short; it is the trigger signal. Supporting material goes in `skills/<skill-name>/templates/` or `skills/<skill-name>/references/`.
- **Agents** live in `agents/<name>.md`. Each one has a single, narrow job and states which connectors it reads from.
- **Connectors** are declared once in `.mcp.json` and described in [README.md](README.md). Add a connector only when a skill actually reads from it.
- **Provider files** hold what is particular to asking one provider's system, the things that change when that system does: how to word a question to it, which conversation a question belongs in, and what to do with an answer only it gives. They live in `providers/<provider>/<job>.md`, one folder per provider, named as its connector is keyed in `.mcp.json` (`providers/cais/ask-caisey.md`). Skills and agents state connector behaviour generically and never describe one provider's, so that description goes here. `source-extract`, which makes the plugin's reads of a connected system, lists `providers/` before its first call and reads the folder for the system it was sent to, and `research-read`, which searches a connected research platform for the topics a skill hands it, does the same for that platform. Post-meeting reads a research provider's folder before its one search for the piece a meeting's action item names. A skill whose lead can finish one of those reads itself tells the lead to do the same, in the same generic words, and a skill whose output carries a provider's citations tells its lead to read them too when the advisor asks to see a source that provider cited. Onboarding reads the folder of each system the advisor has just connected, for an example to show a new advisor that needs no client data (`providers/cais/new-advisor-example.md`). So a provider's files are read whenever a skill reads that provider, shows a source it cited, or shows what it offers once connected, and at no other time: unlike `partials/`, nothing here is attached when a skill loads.
- **Partials** in `partials/` are passages several skills share, each attached where a `SKILL.md` names it as `@${CLAUDE_PLUGIN_ROOT}/partials/<path>`.

## Design rules

- **No client data in the repo.** Demo material must be clearly fictional. Never paste real statements, holdings, names, or account numbers, even redacted.
- **Every write to an external system pauses for advisor approval.** A skill may draft a CRM note, task, or client message, but it must stop and ask before anything leaves the session.
- **No trade recommendations or execution.** Skills describe options and surface data; the advisor decides.
- **Client-facing output routes through `/compliance`.** If a skill produces something a client might see, say so in the skill and point at the compliance check.
- **Degrade gracefully.** When a connector is not available, fall back to paste or upload rather than failing.

## Checks

Before pushing, confirm `.claude-plugin/plugin.json`, `.claude-plugin/marketplace.json`, and `.mcp.json` are valid JSON and that any relative paths referenced from a `SKILL.md` exist. The `check-mcp-urls` workflow probes every connector URL on pull requests that touch `.mcp.json`.

## Reporting issues

You can open a GitHub issue, but this repository is not actively monitored and issues may not receive a response. For security concerns, follow [SECURITY.md](SECURITY.md) instead.
