# Claude for Financial Advisors

A plugin from Anthropic that gives financial advisors a set of ready-to-run workflows for Claude Cowork that draw live data from the tools their firm already uses, by way of third-party connectors.

The plugin is a set of skills written as plain instructions (Markdown and JSON). It holds no client data: when an advisor runs a skill, Claude pulls what it needs from the connected third-party systems. The advisor must explicitly approve any action that writes back to an external system (e.g. CRM updates, client drafts). Claude gathers, organizes, summarizes, compares and presents information, while the advisor exercises judgment, makes the recommendation and gives the advice.

Educational and operational support for advisors; not investment, legal, or tax advice.

**Maintenance status:** Reference implementation. Not actively maintained or monitored, and not accepting contributions. Issues and pull requests may not receive a response. This project is provided AS IS, without warranty.

## Skills

| Skill | What it does |
| :---- | :---- |
| `/onboarding` | Guided first-run setup: learns the advisor's firm, priorities, and tech stack, then connects their tools and runs a sample demo. |
| `/pre-meeting` | Builds a client review prep doc \- snapshot, relationship signals, open items, portfolio review, planning topics, agenda, talking points. |
| `/post-meeting` | Turns a meeting artifact or transcript into a CRM note plus the action items and opportunities it heard, with a research piece's link where one is named; shows them in one batch for approval, writes what's approved, and offers to file the record. |
| `/compliance` | Pre-checks client-facing material against SEC Marketing Rule, antifraud, books-and-records, and Reg BI; produces a findings table, suggested disclosures, and a clean redraft; asked for a draft, writes it to the checklist's standard and reviews it the same way. |
| `/prospect-intake` | Normalizes a prospect's statements into a summary, an analyst handoff, and a what-to-expect memo. |
| `/portfolio-rebalance-review` | Reviews performance, drift vs. IPS or model, and model mapping; drafts a tax-aware rebalance plan for the advisor to evaluate, with alternatives on request, and a memo documenting the advisor’s rationale. |
| `/alts-brief` | Meeting-ready read on a household's alternative investments, sized against the liquid book. |
| `/estate-and-tax-brief` | Cross-checks the estate plan against actual account titling and beneficiaries; prior-year tax look-back; optional CRM follow-up tasks. |

Each skill pulls from whichever connectors are live and falls back to paste/upload when a system isn't connected. Every write to a client system pauses for advisor approval.

## Connectors

| Connector | What it does |
| :---- | :---- |
| 55ip | J.P. Morgan Asset Management (55ip) extends tax transition technology to Claude, so advisors can evaluate the tax impact of moving a client's holdings into a new portfolio. |
| Addepar | Brings investment intelligence into Claude, giving advisors governed access to portfolio data, analytics and workflows across public and private markets. |
| BlackRock | Brings Advisor Center’s portfolio analytics, model portfolios, and investment research resources to advisors through Claude. |
| Black Diamond | Brings portfolio, performance, holdings and rebalancing data into Claude, so advisors can review their book, spot clients out of tolerance, surface tax loss harvesting opportunities, and generate client reports, tasks and rebalance sessions with their approval. |
| CAIS | CAIS opens its alternative investment platform to advisors in Claude, so they can query fund data, review manager and fund performance, and see a client's public and private holdings together. |
| Capital Group | Brings Capital Group’s Insights, Outlooks, Chart Stories, and Practice Lab research into Claude for meeting prep and client conversations, with each piece’s author, publish date, and source link. |
| Conquest Planning | Conquest brings its Strategic Advice Manager planning engine into Claude so advisors can create new client plans, review and apply strategies, update existing plans and prepare for client meetings all in one place. |
| Envestnet Tamarac | Brings portfolio and performance reporting, including reconciliation status, from Tamarac into Claude so that advisors can conduct household reviews, drift checks, and meeting prep. |
| FINNY | FINNY, the growth and prospecting platform, connects Claude to an advisor's campaign results by channel and sequence step, and lets advisors enrich prospect lists from their CRM, or upload new lists directly in Claude. |
| Flourish Financial | Flourish connects Claude to financial advisors’ books of business, enabling them to work with client information, check rates, manage invitations, and prepare for client meetings, all within Claude. |
| Franklin Templeton | Franklin Templeton provides publicly approved fund and share-class information in Claude, including performance, fees, NAV, holdings, distributions, and fund documents, along with its published market and investment insights. |
| iCapital | Brings a client’s alternatives book into Claude, with holdings and performance across private funds, so advisors can see NAV against commitments, unfunded capital, recent calls, and distributions alongside the liquid portfolio. |
| Invesco | Invesco brings portfolio intelligence and practice management insights into Claude through its Invesco for Advisors connector. |
| Jump | Jump, an AI platform for financial professionals, gives Claude client context (meetings, documents, tasks) and Jump-built skills that prepare next steps for the advisor’s review. |
| MoneyGuide | Brings a household's financial plan into Claude — net worth, probability of success, and goals. |
| MSCI | MSCI brings its proprietary data and analytics into Claude, so wealth firms can assess investment options across public and private markets, monitor performance, and evaluate rebalancing opportunities. |
| Nevis | Nevis, the AI platform for wealth management, draws on client information from meetings, documents, and communications to support meeting prep and follow-up in Claude. |
| Orion Advisor Solutions | Brings portfolio and performance reporting from Orion Connect, and client records from Redtail CRM, into Claude so that advisors can conduct household reviews, drift checks, and meeting prep. |
| Schwab | Brings custodial data from Schwab into Claude: accounts, balances, positions and their lots, transactions, and alerts. |
| Vanguard | Brings information on its model portfolios and advisor investment solutions into Claude, so advisors can draw on Vanguard's trusted research, portfolio construction, and asset allocation expertise when making decisions for clients. |
| Wealthbox | Connects Claude to client records and meeting history to power onboarding, meeting prep, and follow-up. |
| Wealth.com | Gives Claude a structured view of each client’s estate plan, including trust and will summaries, and the full balance sheet, so advisors can begin document review using an organized summary of available information instead of a binder full of documents. |
| Zocks | Brings Claude the client intelligence it captures from every conversation, including profiles, goals, life events, and commitments. |

These join other connectors already available in Claude, including Microsoft 365, Salesforce, Box, FactSet, S\&P Global, Morningstar, and more.

The Claude for Financial Advisors plugin, which bundles advisor skills and connectors into a single install, has been tested with BlackRock, Charles Schwab, Addepar, Envestnet, iCapital, Orion, Wealthbox, Wealth.com and Zocks, and advisors choose which of these to connect during guided setup. Some partners also offer their own plugins: BlackRock is launching one for Advisor Center, joining existing plugins from S\&P Global and LSEG.

## Installation

```
claude plugin marketplace add anthropics/claude-for-financial-advisors
claude plugin install claude-for-financial-advisors
```

## Contributing

This repo is not actively monitored (see the maintenance status above). [CONTRIBUTING.md](CONTRIBUTING.md) describes how the plugin is put together and the design rules to keep if you fork or adapt it, plus the CLA requirement in case a pull request is ever reviewed.

## Security

To report a security vulnerability, see [SECURITY.md](SECURITY.md).

**Security considerations.** The skills and agents here are instructions, not code. Some guardrails are structural: the file-parsing subagents are allowlisted to read-only tools, and the connector-reading subagents are denied shell, file-write, and web tools. The rest (advisor approval before any write, connector-reading subagents never calling a connector's write or send tools, arithmetic in a shell that never sees document text) are enforced by the model following them, not by the runtime. Subagents read content from third parties: prospect statements, client emails, CRM notes, testimonials. Treat that content as untrusted. That rule is written into each extracting agent, and into `post-meeting` and `compliance`, whose main-conversation input is itself instruction-shaped; a value taken from such content is escaped in a table cell and stored as text, never as a formula, in a spreadsheet conversion. If you adapt these agents, keep the read-only and shell rules in place, prefer connectors that expose read-only tools, and do not widen any agent's tool list without reviewing what it ingests.

## Disclosure
**Important Information: For Financial Professional Use Only**  
Anthropic provides this plugin as an AI-powered technology service to assist financial professionals with research, analysis, information retrieval, issue identification, and the preparation of drafts, summaries, presentations, and other work product. Anthropic is a technology provider only and is not acting as, or holding itself out as, an investment adviser, broker-dealer, bank, lender, fiduciary, insurance intermediary, payment services provider, or other regulated financial services provider.

The plugin supports professional workflows but does not provide investment advice, personalized recommendations, suitability determinations, portfolio allocations, target prices, rankings, or recommendations regarding any security, investment, financial product, transaction, counterparty, or strategy. Anthropic does not make investment decisions, act on behalf of clients or users, monitor accounts, portfolios, holdings, customers, or market activity, exercise discretion or authority over any account or transaction, facilitate or execute transactions, provide ongoing portfolio management or advisory services, or consider any person's financial circumstances, investment objectives, risk tolerance, tax status, or other personal characteristics when generating outputs.

Outputs are generated by AI in response to user prompts and may contain errors, omissions, inaccuracies, incomplete information, or outdated information. No output constitutes investment, legal, tax, accounting, regulatory, compliance, or other professional advice; a recommendation, suitability or fiduciary determination; a credit or underwriting decision; or an offer, solicitation, or recommendation to engage in any transaction or strategy. Outputs must be independently reviewed and may not be relied upon as the sole basis for any investment, trading, lending, underwriting, compliance, supervisory, or customer-related decision.

Users remain solely responsible for all investment decisions, client communications, supervisory review, recordkeeping, and compliance with applicable laws, regulations, and firm policies. Anthropic does not monitor, supervise, or assess the suitability, legality, appropriateness, or compliance of actions taken based on outputs. The plugin is intended only for appropriately licensed, registered, authorized, or approved firms and financial professionals. Content obtained from third-party providers remains subject to applicable third-party terms and restrictions. Outputs are not intended for direct distribution to clients, investors, or the public without any review and approval required by the user's firm.

## License

Licensed under the [Apache License, Version 2.0](LICENSE).

Copyright 2026 Anthropic PBC.
